---
title: Link a cloud account
url: https://platform.claude.com/docs/en/manage-claude/linked-cloud-accounts/setup
description: Identify an AWS account, Google Cloud project, or Azure subscription in the Verification Portal, grant verification access in your cloud, and verify.
---

You work in the Verification Portal, and an admin of the cloud account runs a short setup in your cloud. The result is a [linked cloud account](https://platform.claude.com/docs/en/manage-claude/linked-cloud-accounts), which you can’t unlink yourself.

Don’t link with these steps in two cases:

* If your own customers use Claude through your product on Claude in Microsoft Foundry, don’t link the Azure subscription yourself. Your Anthropic account team links your Foundry organization instead. For what to send them, see [If you use Microsoft Foundry](https://platform.claude.com/docs/en/manage-claude/user-profiles/platforms#microsoft-foundry) in Use user profiles on a cloud platform.
* To get Enterprise Frontier Safeguards (EFS) or zero data retention (ZDR) on Amazon Bedrock, start the link from AWS. For EFS, follow [Enterprise Frontier Safeguards on Amazon Bedrock](https://platform.claude.com/docs/en/manage-claude/enterprise-frontier-safeguards/setup-amazon-bedrock). For ZDR for your end customers, follow [Set up ZDR for your end customers](https://platform.claude.com/docs/en/manage-claude/user-profiles/offer-zero-data-retention?cloud=aws_bedrock#set-up-zdr). For ZDR for your company’s own use, ask your account team how to start.

## Before you begin

You need the following:

* **A role that can link accounts:** Admin in the Claude Console, or Owner or Primary Owner on a Claude Team or Claude Enterprise plan. You need it in every organization that’s linked to yours in the portal.
* **An admin of the cloud account:** An AWS account admin, a Google Cloud project owner, or an Azure directory admin and subscription owner.
* **Separate accounts, if you have both uses:** Keep internal use and customer use in separate accounts.
* **For Azure, a Claude model:** It has to be [deployed in Microsoft Foundry](https://learn.microsoft.com/en-us/azure/foundry/foundry-models/how-to/use-foundry-models-claude) in the subscription already.

## 1. Check for reasons to wait

Contact your account team before you link in any of these cases:

* The account already has ZDR or a data retention exemption.
* You offer end customers ZDR. Plan how to [separate eligible traffic](https://platform.claude.com/docs/en/manage-claude/user-profiles/check-eligibility#separate-eligible-traffic) before you link anything.
* Another of your Anthropic organizations uses the account, such as the one behind Claude Models on Google Cloud (Anthropic managed) or Claude Platform on AWS.
* You want to link an AWS GovCloud (US) account or its associated standard account.

If you offer EFS to your customers, don’t open the portal from your internal organization yet, and don’t switch to it in the portal. Until that organization is linked to the one that serves your customers, either can block the link. [Get Enterprise Frontier Safeguards for your internal organization](https://platform.claude.com/docs/en/manage-claude/enterprise-frontier-safeguards/platforms-internal-organization) has the order to follow.

## 2. Open the portal in the right organization

<Warning>
  Check which organization you’re signed in to, because you can’t move the account to another one yourself.
</Warning>

Sign in to the [Verification Portal](https://portal.anthropic.com). If you sign in to the Claude Console through AWS or Google Cloud, click **Open Verification Portal** on the Console’s [Grants or Programs](https://platform.claude.com/settings/grants) page instead. If your company has no Anthropic organization, create a free account in the portal and select **Company or organization**.

The current organization’s name is at the bottom of the portal’s sidebar, and you can click it to select another. Which organization to link from depends on why you link:

* **For a program:** The organization that has the program or is applying for it
* **To send user profile IDs:** The organization that creates your user profiles, as [Use user profiles on a cloud platform](https://platform.claude.com/docs/en/manage-claude/user-profiles/platforms) explains
* **For both, from two organizations:** Ask your account team which to use

## 3. Enter the account’s ID

Open [your linked accounts](https://portal.anthropic.com/linked-accounts) and click **Link account**. Select your cloud, enter the account’s ID, and click **Next**:

* **AWS:** The 12-digit account ID. Then, answer **Which kind of AWS account is this?**
* **Google Cloud:** The project ID, not the project number.
* **Microsoft Azure:** The subscription ID and the directory (tenant) ID.

The portal shows the setup for that account.

## 4. Grant verification access

In the account that you entered, run the setup exactly as the portal shows it, because verification checks for exactly that setup. It gives Anthropic this access:

* **AWS:** A role named `AnthropicVerification`, whose only permission is to read its own definition
* **Google Cloud:** Read-only access to the project’s basic details and its IAM policy
* **Microsoft Azure:** The Reader role on the subscription, which can view its resources and settings, and some data such as logs

If your cloud admin is someone else, send them the commands. For AWS, click **Or use the AWS CLI** to see them. For Azure, also send the directory (tenant) ID, and give the first command to someone with a Microsoft Entra role such as Cloud Application Administrator. A subscription owner runs the second.

When the setup finishes, click **I’ve granted access**. From then on, the portal saves the attempt, but only in that browser.

## 5. Say what the account is used for

For an AWS account or a Google Cloud project, the portal can ask what the account is used for. Some access levels work only with **Internal use**, and you need Anthropic support to change the answer later:

* **Internal use:** Assistants, coding help, or data analysis for you or your team
* **Customer use:** A product or service that people outside your business use, even if it’s free or your end users can’t prompt the model

## 6. Verify the link

Click **Verify**. When the portal says that the account is linked, follow any further prompts and click **Done**.

**Done** opens the account’s page, where the status is **Linked**. The portal lists a Google Cloud project by its project number, not by the project ID that you entered. For any other status or an error, find the fix in [Linked cloud accounts troubleshooting](https://platform.claude.com/docs/en/manage-claude/linked-cloud-accounts/troubleshooting).

## After you link

Linking can leave one more thing to do:

* **For the Cyber Verification Program, on an AWS account or a Google Cloud project:** [Turn on program access for the linked account](https://platform.claude.com/docs/en/manage-claude/linked-cloud-accounts#turn-on-program-access).
* **To send user profile IDs:** Tell your account team which accounts or projects you linked.

## Remove access or unlink the account

You can remove the access that you granted in step 4 at any time. The account’s page in the portal says how, under **How to revoke**. The account stays linked. For an AWS account or a Google Cloud project, you can’t [refresh the linked account](https://platform.claude.com/docs/en/manage-claude/linked-cloud-accounts#refresh-a-linked-account) until you grant the access again.

To unlink an account or move it to another organization, contact your account team or [Anthropic support](https://support.claude.com/en/articles/9015913-how-to-get-support).

## More on linked cloud accounts

<CardGroup cols={2}>
  <Card title="Linked cloud accounts" icon="link" href="https://platform.claude.com/docs/en/manage-claude/linked-cloud-accounts">
    Decide whether to link, and turn on program access
  </Card>

  <Card title="Linked cloud accounts troubleshooting" icon="wrench" href="https://platform.claude.com/docs/en/manage-claude/linked-cloud-accounts/troubleshooting">
    Match what you see in the portal to its fix
  </Card>
</CardGroup>